Loading

Add a prompt to your MCP server

Lesson 98 min

An MCP server can offer a saved message as a prompt. Claude Code and the Claude app list an MCP server's prompts in a menu, so people can send a saved message without typing it out.

For example, a company's developers have built an MCP server with two tools, find_available_rooms and book_room, which Claude can call to find and book meeting rooms. The developers use the MCP server in Claude Code.

The developers hold a team meeting every few weeks, on a different day each time. Before each one, someone sends Claude nearly the same message:

Find an available room for eight people at 9:00 a.m. on March 1. If no room is available at 9:00, try 10:00, then 11:00. Book the first room you find, and tell me which room and time you booked.

Only the date changes from one meeting to the next, but whoever retypes the rest can easily leave out a step, such as trying 10:00 and 11:00. So the developers save the message on the MCP server as a prompt. To book the next meeting, a developer picks the prompt from Claude Code's list of commands, then types the date. Claude gets the whole message with the date filled in.

To add a prompt to your MCP server, write a function that returns the message, with a parameter for each part that changes, and put @mcp.prompt() on the line above it.

Add a prompt with the MCP Python SDK

To turn the room booking message into a prompt, the developers copy the message into a function and put a parameter, day, where the date was:

python
@mcp.prompt()
def book_team_meeting(day: str) -> str:
    """Book the team meeting. Give the day as a date like 2027-03-01."""
    return (
        f"Find an available room for eight people at 9:00 a.m. on {day}. "
        "If no room is available at 9:00, try 10:00, then 11:00. "
        "Book the first room you find, "
        "and tell me which room and time you booked."
    )

The line @mcp.prompt() turns book_team_meeting into a prompt. The MCP Python SDK builds the prompt from three parts of the code:

  • The function's name, book_team_meeting, becomes the prompt's name.
  • The docstring, the text in triple quotes, becomes the prompt's description. Claude Code shows the description next to the prompt in the list of commands that opens when you type /.
  • The parameter day becomes the prompt's argument, an input that a person fills in each time the prompt runs. You can give a parameter a default value so that people can leave it out, but a date has no sensible default. So day has none, and a person must give a date.

Suppose a developer picks the prompt in Claude Code and types the date 2027-03-01. The MCP server then calls book_team_meeting with that date, and the function returns this text:

plaintext
Find an available room for eight people at 9:00 a.m. on 2027-03-01. If no room is available at 9:00, try 10:00, then 11:00. Book the first room you find, and tell me which room and time you booked.

Claude Code puts the text into the conversation as if the developer had typed it. Claude then calls find_available_rooms and book_room to find and book the room.

Run a prompt in Claude Code

When you type / in Claude Code, its list of commands shows the team meeting prompt as /rooms:book_team_meeting (MCP). Here rooms is the name the developers gave the MCP server when connecting it to Claude Code, as shown in Add an MCP server to Claude Code.

To run the prompt, a developer picks it from the list with the Tab key, which fills in the prompt's full name. Then the developer types the date and presses Enter:

plaintext
/mcp__rooms__book_team_meeting 2027-03-01

If the developer leaves out the date, Claude Code doesn't run the prompt and replies that the argument day is missing.

Keep spaces out of argument values

Claude Code splits whatever the developer types after the prompt at each space, so a value with a space needs quotes around it. Suppose a developer leaves out the quotes:

plaintext
/mcp__rooms__book_team_meeting next Monday

Claude Code gives book_team_meeting only the word next and drops Monday without a warning. The message then asks for a room on "next", which isn't a date.

So choose arguments whose values have no spaces, such as a date written as 2027-03-01, and say in the docstring how to write each value. If a value needs several words, ask for them joined with hyphens, such as design-review.

Quick check

The developers add a second prompt, book_room_today, to the MCP server. The new prompt asks Claude to book a room for eight people later today. The message needs the start time. Which argument should book_room_today take?

Key takeaways

  • To add a prompt to your MCP server, write a function that returns the message people would otherwise type, with a parameter for each part that changes, and put @mcp.prompt() above it.
  • After you add a prompt to your MCP server, start a new Claude Code session. Then type /, pick the prompt from the list, and type the argument's value, such as the date, after it.
  • Choose arguments whose values have no spaces, so people don't need to type quotes.
  • Say in the docstring how to write each value, such as 2027-03-01 for a date.