Loading

Add a resource to your MCP server

Lesson 87 min

An MCP server can offer data, such as a document, as a resource. Claude Code and the Claude app show the MCP server's resources in a menu, so a person can pick one and attach it to a message.

A company has an MCP server that lets people book meeting rooms by asking Claude. The company is also planning a spring workshop and needs a room for each talk. The workshop's agenda lists the start and end time of every talk, and the event planners keep it in the company's booking system.

The developers could add an MCP tool that fetches agendas, and Claude would decide when to call that tool. But the person booking the rooms knows exactly what Claude needs and can hand it over. So the developers add the workshop's agenda to the MCP server as a resource.

In Claude Code, the person types @, picks the spring workshop agenda from a menu, and writes "Book a room for each talk." The agenda arrives with the message, so Claude knows when each talk starts and ends and can book the rooms.

To add a resource, write a function that returns the data people will attach, and put @mcp.resource() with an address for the resource on the line above it.

Write a resource with the MCP Python SDK

Here's the agenda resource, written with version 2 of the MCP Python SDK:

python
@mcp.resource("agenda://spring-workshop", mime_type="text/markdown")
async def spring_workshop_agenda() -> str:
    """Start and end time of each talk at the spring workshop."""
    response = await api.get("/events/spring-workshop/agenda")
    response.raise_for_status()  # stop if the booking system returns an error
    return response.text

The line above the function, @mcp.resource(...), turns the function into a resource and gives it two things:

  • An address, agenda://spring-workshop, which every resource needs. Developers call it a URI. Whoever writes the MCP server picks the address, so it doesn't have to match anything in the booking system. The MCP specification says to start the address with something other than https://, unless an app could fetch the data straight from the web without the MCP server. The developers picked agenda:// because the data is an agenda.
  • A MIME type, text/markdown, which is a standard label that tells Claude Code the agenda is written in Markdown.

When someone attaches the agenda, Claude Code asks the MCP server for the resource at that address. The MCP server runs the function, which calls api.get() to ask the booking system for the agenda. Then the MCP server sends back the agenda's text with its address and MIME type:

json
{
  "uri": "agenda://spring-workshop",
  "mimeType": "text/markdown",
  "text": "# Spring workshop, March 12\n\n- 9:00-10:00 Opening talk\n- 10:30-12:00 Design talk\n- 13:00-14:30 Planning talk\n"
}

The function runs every time someone attaches the agenda. So when the planners update the agenda with a talk's new time, the next person who attaches it gets that time.

The spring_workshop_agenda function returns only the spring workshop's agenda. For another event, the developers would add another function with its own address.

Attach a resource in Claude Code

If your MCP server runs on your computer, Claude Code launches it with each session, so after you add the function, start a new Claude Code session. If your MCP server runs elsewhere, deploy the new code. Then type @, and the MCP server's resources show up next to your files. Pick one, and Claude Code attaches it to your message.

Quick check

The planners update the spring workshop agenda in the booking system, moving the design talk from 10:30 to 11:00. Then someone in Claude Code attaches the agenda. What time does Claude see for the design talk?

Key takeaways

  • To add a resource, write a function that returns the data people will attach, such as an agenda, and put @mcp.resource() with an address above it.
  • Have the function fetch the data from the system that keeps it, such as a booking system, so each person who attaches the resource gets the latest version.
  • Unless your function checks who's asking, only add a resource if everyone who can connect to your MCP server is allowed to see the data it returns.
  • After you add a resource, start a new Claude Code session or deploy the new code, then type @ and pick the resource from the menu.