Loading

Add an MCP server to Claude Code

Lesson 415 min

The room booking MCP server now passes every test in the MCP Inspector. Next, the developers give Claude Code the MCP server's tools, so Claude can find and book rooms. One developer wants the tools in every project. The whole team wants the tools in the room booking repository, where the MCP server's code lives.

Adding an MCP server to Claude Code takes one command, claude mcp add. By default, that command saves the MCP server only for you, and only in the project you're in. Claude doesn't have the tools in your other projects, or in a teammate's clone of the repository.

The --scope option of claude mcp add picks where Claude Code saves the MCP server:

  • The file ~/.claude.json in your home folder, for you alone
  • The file .mcp.json in the project's root folder, for everyone who clones the repository

What Claude Code saves in either file is the command that starts the MCP server. Claude Code runs that command on your computer each time you start a session in a project where the MCP server is set up. The MCP server runs until you exit Claude Code. If the MCP server needs an API key, claude mcp add --env saves the key in the file too. Anyone who has the file can read that key.

Add an MCP server with --scope user to use it in all your projects, and with --scope project to share it with your team.

Choose who can use the MCP server

Before you add an MCP server, decide who should use it and in which projects. Then pass the matching scope to --scope:

ScopeWho can use the MCP server?Where is it saved?
local (the default)You, in one project~/.claude.json, under that project's path
userYou, in all your projects~/.claude.json
projectEveryone who clones the project.mcp.json, in the project's root folder

For the room booking MCP server, the developer who wants the tools in every project picks user scope. The team picks project scope, so everyone who clones the room booking repository can use the MCP server.

The scope is fixed once you add the MCP server. To change the scope, remove the MCP server with claude mcp remove and add it again with the new scope.

Quick check

A developer is about to add an MCP server that searches her team's help articles. She wants Claude to have the MCP server's tools in every project she works on. Her teammates won't use the MCP server. Which scope should she pass to --scope?

Add the MCP server for yourself at user scope

At user scope, Claude Code runs the command that starts the MCP server in each project you open. That command has to work from any folder. The developer who wants the tools in every project adds the room booking MCP server like this:

bash
claude mcp add --scope user rooms -- \
  uvx --from "mcp[cli]==2.4.0" mcp run /path/to/server.py

The lone -- after rooms splits the command in two. Everything before the split is for Claude Code itself: the scope and the name rooms, which labels the MCP server's tools. Everything after the split is the command that starts the MCP server. Two parts make that command work from any folder:

  • The uvx part installs the MCP Python SDK in a temporary environment, so the MCP server neither needs nor changes anything in the project you open. The ==2.4.0 part pins the version the developers tested, and the [cli] part adds the SDK's command-line tools.
  • The full path to the MCP server's file lets the SDK's mcp run command find the file from any project. In the command, /path/to/server.py stands in for that path on your computer.

To get uvx, install uv, a Python package manager from Astral.

If your MCP server needs another package, such as requests, add --with requests after uvx. Otherwise, the temporary environment won't have that package, even if you installed the package with pip.

Check that the MCP server connects

In your terminal, claude mcp add replies with two lines. The first starts with Added:

plaintext
Added stdio MCP server rooms with command: uvx --from mcp[cli]==2.4.0 mcp run /path/to/server.py to user config

The second starts with File modified: and gives the full path of the file Claude Code wrote, ~/.claude.json in your home folder.

Added means Claude Code saved the command that starts the MCP server, without running it. A wrong path would show up only mid-session, when Claude doesn't have the tools. To find out whether the MCP server starts, run claude mcp list, which tries to connect to every MCP server and shows each one's status:

What does claude mcp list show?What does the status mean?
✔ ConnectedThe MCP server started and is ready to use.
✘ Failed to connectThe MCP server didn't start.

When the MCP server fails, the line that claude mcp list prints doesn't say what went wrong. For a wrong path, the line reads:

plaintext
rooms: uvx --from mcp[cli]==2.4.0 mcp run /path/to/server.py - ✘ Failed to connect — CONNECTION_CLOSED: Connection closed

To see the real error, run the MCP server's command yourself. That's the part of your claude mcp add command after the lone --:

bash
uvx --from "mcp[cli]==2.4.0" mcp run /path/to/server.py

If the MCP server's file isn't at that path, the output names the problem:

plaintext
File not found: /path/to/server.py

Inside a Claude Code session, the /mcp command marks each MCP server with ✔ if it's connected or ✘ if it failed to connect.

Share the MCP server with your team at project scope

At project scope, claude mcp add saves the MCP server in the .mcp.json file in the project's root folder. The team commits that file, so every clone of the repository has it. In the room booking repository's root folder, a developer runs:

bash
claude mcp add --scope project rooms -- \
  uvx --from "mcp[cli]==2.4.0" mcp run path/to/server.py

This time the path is relative, so the command that starts the MCP server works wherever a teammate cloned the repository. Each time a teammate starts a session in the repository, Claude Code runs that command on the teammate's computer.

What each teammate needs

For the MCP server to work on a teammate's computer, that teammate needs to:

  • Install uv.
  • Run the booking API that the MCP server calls.
  • Start claude in the repository's root folder. From a subfolder, Claude Code looks for path/to/server.py inside that subfolder, and the MCP server fails to connect.

Approve the MCP server

The first time a teammate starts an interactive session in the repository, Claude Code asks the teammate to approve the MCP server. Normally, Claude Code won't start a repository's MCP server in an interactive session until you approve it. Until the teammate approves, claude mcp list shows ⏸ Pending approval. Running claude -p with a single prompt skips this approval and starts project MCP servers right away.

When two scopes save the same name

The developer who added rooms at user scope now has two entries named rooms in the repository. Claude Code uses only one, in this order: local, project, user. So in an interactive session inside the repository, the team's rooms entry wins once the developer approves it. Until then, Claude Code uses the developer's own entry.

Keep API keys out of the shared .mcp.json file

Your own system's API probably needs an API key. Suppose the room booking MCP server reads its API key from the environment variable ROOMS_API_KEY.

Save the API key at user scope

At user scope, --env saves the API key in ~/.claude.json in your home folder. Because that file sits outside the repository, it never gets committed with the project. Remove the rooms entry you added for yourself earlier, then add rooms again with --env. YOUR_KEY stands for your real API key:

bash
claude mcp remove rooms --scope user
claude mcp add --env ROOMS_API_KEY=YOUR_KEY --scope user rooms -- \
  uvx --from "mcp[cli]==2.4.0" mcp run /path/to/server.py

Leave the API key out at project scope

At project scope, --env would write the API key into .mcp.json, a file that everyone who clones the repository can read. Instead, open .mcp.json and write ${ROOMS_API_KEY} in the empty env field of the rooms entry:

json
{
  "mcpServers": {
    "rooms": {
      "type": "stdio",
      "command": "uvx",
      "args": ["--from", "mcp[cli]==2.4.0", "mcp", "run", "path/to/server.py"],
      "env": { "ROOMS_API_KEY": "${ROOMS_API_KEY}" }
    }
  }
}

That way, .mcp.json contains only the variable's name. Each teammate sets the environment variable ROOMS_API_KEY to a personal API key in the shell before starting Claude Code:

bash
export ROOMS_API_KEY=YOUR_KEY
claude

When the session starts, Claude Code replaces ${ROOMS_API_KEY} with that API key. If a teammate hasn't set ROOMS_API_KEY, the MCP server gets the text ${ROOMS_API_KEY} in place of an API key. In that case, claude mcp list shows the warning Missing environment variables: ROOMS_API_KEY.

Quick check

A team's MCP server translates text by calling a translation service's API. The MCP server reads the service's API key from the environment variable TRANSLATE_KEY, and each developer has a personal API key. What should the env field in the team's shared .mcp.json contain?

Key takeaways

  • Add your MCP server with --scope user to use it in all your projects, or with --scope project to share it with everyone who clones the repository.
  • Make sure the command that starts your MCP server works wherever Claude Code runs it, and run claude mcp list to check that your MCP server connects.
  • Keep API keys out of .mcp.json by naming environment variables, such as ${ROOMS_API_KEY}.
  • Review each change to .mcp.json as carefully as code, because the file holds commands that Claude Code runs on your computer.