Loading

Choose between MCP tools, resources, and prompts

Lesson 710 min

MCP tools let Claude take actions and fetch data, but an MCP server can also have resources and prompts. A resource is data, such as a document, and a prompt is a saved message.

Claude Code and the Claude app can each connect to your MCP server and ask for a list of everything on it. The tools go to Claude, so a person can ask Claude to use a tool but can't run one like a command. Resources and prompts show up in menus, where the person can attach a resource to a message or send a prompt instead of typing it out.

To see why you'd want more than tools, suppose a company has an MCP server that lets staff book meeting rooms by asking Claude. The MCP server has two tools:

  1. find_available_rooms lists the rooms that are available at a given time.
  2. book_room books a room.

The company also keeps an agenda for each of its events, listing the time of every session. A staff member planning the spring workshop wants Claude to book a room for each session. The developers could add a tool that searches the agendas, but then Claude has to work out which agenda the staff member means. The staff member already knows, so the developers add each agenda as a resource.

In the Claude app, the staff member picks the spring workshop agenda from a menu and writes, "Book a room for each session." The agenda arrives with the message, so Claude reads the session times and books the rooms.

Add tools to your MCP server for what Claude does and looks up, and add resources and prompts for what a person gives Claude.

How tools, resources, and prompts differ

The MCP specification separates tools, resources, and prompts by who decides to use them. Here's who does what in Claude Code:

  • Claude calls tools. Claude reads each tool's description and calls the tool when a task needs it.
  • A person attaches resources. The person types @ and picks a resource, and Claude Code adds the resource's contents to the message.
  • A person sends prompts. The person types / and picks a prompt from the list of commands, and Claude Code adds the saved message to the conversation. A prompt can also have blanks for short values, such as a date.

There's one exception: Claude can also find and read resources itself, because Claude Code has built-in tools for listing and reading them. Attaching a resource is how you make sure Claude has it.

To add a resource or a prompt, you write a function in your MCP server's code that returns the data or the message. For example, an agenda's function returns the agenda's current text, so whoever attaches it gets the latest session times. Later lessons show how to write a resource and write a prompt.

When to add a tool, a resource, or a prompt

The right choice depends on what you're adding to your MCP server. Here are four rules of thumb, each with an example from the room booking MCP server:

  1. Add a tool for an action.
    • Why: A resource is read-only and a prompt is just a message, so neither can change anything.
    • Example: booking a room.
  2. Add a tool for data that Claude looks up during a task.
    • Why: Claude can call a tool whenever the task needs fresh data, but an attached resource shows the data as it was when the message was sent.
    • Example: the available rooms. Rooms get booked all day, so Claude checks which are available while booking one. That makes find_available_rooms a tool, even though it only reads data.
  3. Add a resource for data that a person should be able to attach.
    • Why: When a person already knows which data Claude needs, picking it from a menu is quicker than describing it or pasting it in. In Claude Code, Claude can also find and read the resource itself.
    • Example: the spring workshop agenda.
  4. Add a prompt for a message that people send often.
    • Why: People pick the saved message instead of retyping it, so nobody leaves out a detail.
    • Example: a team's weekly message, "Book a room for our team meeting next Monday at 10 a.m." Claude then calls find_available_rooms and book_room.

If you're torn between a resource and a prompt, ask whether the text is the whole message. The weekly booking message is the whole message, so it's a prompt. The agenda goes along with a message that a staff member writes, so it's a resource.

Quick check

A team keeps a design document for each feature of its product. A developer who starts on a feature knows which document describes it and writes new instructions for Claude Code each time. How should the team's MCP server offer the design documents?

Which apps support resources and prompts

Not every app supports resources and prompts, so first check which apps will connect to your MCP server:

  • Claude Code and the Claude app support tools, resources, and prompts.
  • An app you build with the Claude API can currently use only tools if it connects through the MCP connector, a beta feature that handles the connection for you.

So if your app uses the MCP connector, add a tool for any data Claude needs.

For example, suppose the company builds its own booking app with the MCP connector. The MCP connector supports only tools, so that app can't use the agenda resources. Instead, the developers add a tool that returns an agenda.

Quick check

A company's MCP server offers its product manuals as resources. The developers build an app with the Claude API to answer customers' questions, and the app reaches the MCP server only through the MCP connector. What should the developers add to the MCP server so that Claude can read the manuals?

Key takeaways

  • Add a tool for any action, and for data that Claude looks up during a task.
  • Add a resource for data that a person should be able to attach, so nobody has to describe it or paste it in.
  • Add a prompt for a message that people send often, so nobody has to retype it.
  • If Claude shouldn't read something, don't put it in a resource, because Claude can find and read resources itself in Claude Code.
  • If your app reaches your MCP server only through the MCP connector, offer the data Claude needs as a tool.