Loading

Choose between direct API calls, a CLI, and an MCP server

Lesson 18 min

A company has an internal API that staff use to book meeting rooms in the company's offices. The staff want to book rooms by asking Claude something like "Find a room for six people tomorrow at 2 p.m." How should Claude reach the room booking API?

Claude could reach the room booking API through direct API calls, a command line tool (CLI), or an MCP server.

Only a hosted MCP server would work in chat, in Claude Code, and in apps the company builds. Direct API calls would work only within the app, and a CLI would work mainly in Claude Code.

Three ways for Claude to reach your API

Here's how Claude would book a room through direct API calls, a CLI, or an MCP server:

  • Direct API calls would come from an app the company builds with the Claude API, such as a help page on the company intranet. The help page would offer Claude a book_room tool and book the room through the room booking API directly.
  • A CLI would let developers book rooms by typing a command in a terminal, such as rooms book --people 6 --at 14:00. Claude Code would run that same command on a developer's computer. If the CLI already exists, the company wouldn't need to build anything new.
  • An MCP server would give Claude a book_room tool and book the room through the room booking API. MCP (Model Context Protocol) is an open-source standard, so any app that supports MCP can use the same server.

The company would host a remote MCP server on the internet so that chat on the web and on phones can reach it. Hosting would take a little more work up front. A local MCP server would run on one person's computer instead, where Claude Code or the Claude desktop app could use it but chat on the web or on a phone couldn't.

Pick between direct API calls, a CLI, and an MCP server

To choose, find the row that matches the people who need your system:

If the people who need your system useThen use
Chat in the Claude app, on the web, desktop, or phoneA remote MCP server
Claude Code, and your system has no CLIA local or remote MCP server
Claude Code on their own computers, and your system already has a CLIThe CLI
Only one app that you build with the Claude APIDirect API calls
More than one of theseA remote MCP server

The company's staff ask Claude in chat on their computers and phones, so the company should build a remote MCP server.

Quick check

Support staff at an online store use Claude in chat on their phones. The staff want Claude to look up customer orders. The store's developers want Claude Code to look up the same orders, and they already have a CLI for the order system. What should the store build?

Checks for a remote MCP server or a CLI

If you choose a remote MCP server, check three things first:

  1. Chat in the Claude app connects to a remote MCP server from Anthropic's cloud, not from your own computer. So the server has to be reachable over the public internet, on the standard HTTPS port (443). A server on a private network, behind a VPN, or blocked by a firewall won't connect.
  2. A remote MCP server with no sign-in accepts requests from anyone who has its URL. Anyone with the room booking server's URL could book rooms. So add a sign-in before real users connect.
  3. On Claude's Team and Enterprise plans, an Owner of the organization adds a remote MCP server for everyone in it. In the Claude app, members can use the server only after an Owner adds it, so check with an Owner before you build.

If you choose a CLI, check two things first:

  1. Claude can do anything the CLI's saved sign-in allows. If the room booking CLI is signed in as an admin who can cancel any booking, Claude can cancel any booking too. Because Claude Code can run commands on its own, sign the CLI in with an account that can do only what Claude needs.
  2. Claude Code can also work in a cloud session, which starts on a new virtual machine with a copy of your code. So a CLI set up on your own computer can be missing or signed out there.

Key takeaways

  • A remote MCP server lets Claude use your system in chat, in Claude Code, and in apps you build with the Claude API.
  • A CLI fits when people use only Claude Code, and direct API calls fit when only one app needs your system.
  • Chat connects to a remote MCP server from Anthropic's cloud, so the server must be reachable over the public internet.
  • Require a sign-in on your MCP server, and sign your CLI in with an account that can do only what Claude needs.