Before you host your MCP server at a public URL, decide who can use it. Sign-in, formally called authentication, keeps outsiders from calling your tools. Some kinds of sign-in also tell your tools which person is using Claude.
For example, a company has an MCP server that lets staff book meeting rooms by asking Claude. The company's developers are about to host it at a public URL. Staff already sign in to the Claude app, but that doesn't protect the MCP server. Anyone who finds the URL can call the MCP server's tools from a script, without going through Claude.
The developers could block outsiders by creating an API key for the MCP server. But the Claude app stores one API key for the whole company, so the MCP server couldn't tell who made each booking.
Instead, the developers choose OAuth, a standard that lets each person sign in with their own account. The company enters the MCP server's URL in the Claude app's organization settings, under Connectors. A staff member then finds the MCP server in their own list of connectors and clicks Connect, which opens the company's usual sign-in page. Once the staff member signs in, Claude can book rooms in that person's name.
Choose an API key when you only need to block outsiders, or OAuth when you also need to know who each user is.
How the three sign-in options work
Claude supports three options: an API key, OAuth, and no sign-in. With no sign-in, your MCP server runs its tools for anyone who has its URL. Choose no sign-in only if all your tools are safe for anyone on the internet to use.
With an API key or OAuth, Claude sends a secret with every request to your MCP server:
- An API key is a long password for your MCP server. You generate it once, for example with Python's
secrets.token_urlsafe()function, and store it where your MCP server can read it. Whoever sets up your MCP server in the Claude app or Claude Code enters that API key. On Team and Enterprise plans, an Owner enters one API key in the Claude app for all members to share. So don't rely on an API key to identify a person. - An OAuth access token is a temporary secret that identifies one person. Claude gets the access token after the person signs in through your identity provider, the service that manages your users' accounts.
Claude sends the secret but doesn't check it. Your MCP server must check it on every request and must refuse any request that fails the check:
- With an API key, your code reads the key from a request header(opens in new tab) and compares that key with the copy you stored.
- With OAuth, your code checks that your identity provider issued the access token for your MCP server. The MCP Python SDK's authorization guide(opens in new tab) shows where to put that check.
With OAuth, your code also decides what each person is allowed to see or change. Many identity providers let anyone sign up, so a staff-only MCP server that uses OAuth must check that each person belongs to a staff group.
Choose a sign-in option
To choose a sign-in option, answer two questions about your tools:
- Are all your tools safe for anyone on the internet to use? A tool is safe if it reads only public data, changes nothing, and costs you little to run. If all your tools are safe, you can skip sign-in, just like a public website would.
- If not, does any tool need to know who each user is? Choose OAuth if any tool needs to record who did something, show a person's own data, or be limited to some members of an organization. Otherwise, choose an API key, which takes less setup.
Here are the answers for three MCP servers:
| What does the MCP server do? | Safe for anyone? | Needs to know who each user is? | Which option? |
|---|---|---|---|
| Searches public help pages | Yes | No | No sign-in |
| Searches the staff handbook | No | No | API key |
| Books meeting rooms for staff | No | Yes | OAuth |
In the room booking example, the company's developers could use an API key and have Claude send each staff member's name as a tool input. But then anyone on staff could ask Claude to book a room in a coworker's name. With OAuth, the access token tells the MCP server who the staff member is.
If you choose OAuth, plan for two things:
- An identity provider that works with Claude. Check yours against the requirements in Claude's authentication guide(opens in new tab) before you start building. Ideally, your identity provider supports Client ID Metadata Documents (CIMD)(opens in new tab), the recommended way to recognize apps like Claude. Dynamic Client Registration is an older way that still works with Claude but is deprecated in the MCP specification.
- A separate secret for any other API that your tools call. The access token that Claude sends is only for your MCP server, and the MCP specification(opens in new tab) forbids passing it on to another API. So when the room booking tools call the company's booking system, the MCP server uses its own API key for that system.
A company's MCP server lets Claude publish posts to the company blog. Only the marketing team should publish posts. The whole company uses the Claude app on a Team plan. Which option should the company's developers choose?
Ask for sign-in only when a tool needs it
Your MCP server can let people use its safe tools without signing in. When someone uses a tool that needs sign-in, Claude asks them to sign in first. Many websites work the same way: anyone can browse them, but you sign in to see your account. This setup works only with OAuth.
For example, an online store's MCP server has two tools: one searches products, and the other lists a customer's orders. Here's what happens when a customer uses them:
- The customer asks Claude about a product. Claude searches products and answers, with no sign-in.
- The customer asks about an order. Claude calls the tool that lists orders, which needs sign-in.
- The request has no access token, so the store's MCP server refuses it with a
401error. - The Claude app shows a Connect button in the chat, and the customer signs in to the store.
- Claude calls the tool again, this time with an access token.
Claude's documentation calls this setup lazy authentication(opens in new tab). In the Claude app, its setting is Sign in when needed. Lazy authentication takes extra code, so choose it only if some of your users may not have an account yet.
In the room booking example, the company's developers require sign-in for every tool, because even the list of available rooms is for staff only.
A public library's MCP server has three tools. The search_catalog tool finds books, list_borrowed_books shows what a member has checked out, and reserve_book sets a book aside for a member. Which tools can safely work without sign-in?
Key takeaways
- Skip sign-in only for tools that are safe for anyone to use.
- Choose an API key to block outsiders, or OAuth when you also need to know who each user is.
- Make your MCP server check every API key or access token.
- Never pass a person's access token on to another API.