Claude Academy
Explore
Webinars
Loading
Quiz 1 of 1 · Build an MCP server
Course quiz
Academy
/
Courses
/
Build an MCP server
Build an MCP server
Course quiz
Quiz
15 min
Loading
Previous lesson
Keep long-running MCP tools from timing out
Up next
Completion badge
Quiz 1 of 1 · Build an MCP server
Course quiz
What an MCP server is for, and a first example
Choose between direct API calls, a CLI, and an MCP server
Build MCP tools around the tasks people ask Claude to do
Test MCP tools with the MCP Inspector
Add an MCP server to Claude Code
Write tool descriptions and error messages
Write descriptions for your MCP tools
Write error messages for your MCP tools
Choose what to expose
Choose between MCP tools, resources, and prompts
Add a resource to your MCP server
Add a prompt to your MCP server
Serve it to other people
Give your MCP server a URL
Choose a sign-in option for your MCP server
Pass data from one MCP tool to another
Keep long-running MCP tools from timing out
Quiz
Course quiz
Quiz
Completion badge