When Claude calls several of your MCP server's tools in a row, one tool often needs something that another tool made. Older versions of MCP put a series of tool calls into one group, called an MCP session. But the current version has no MCP sessions, so your MCP server needs another way to tell which tool calls belong together.
A coat check solves the same problem. You hand over your coat and get a ticket. Later, you hand back the ticket, and the attendant finds your coat.
For example, a company has an MCP server that lets staff book meeting rooms by asking Claude. Some events need several rooms, such as a team offsite with a main room and two breakout rooms. Staff often add the rooms one at a time, over several days. The create_event tool starts planning an event. The add_room tool books a room for an event.
Here's what happens when a staff member named Ana plans a team offsite:
- Ana asks Claude to start planning the offsite, and Claude calls
create_event. - The MCP server saves the new event and gives Claude an ID for the event.
- Ana asks Claude to add room 3 for Monday at 10 a.m.
- Claude calls
add_roomand hands back the ID. The MCP server finds Ana's offsite and books room 3 for the offsite.
The MCP specification(opens in new tab) calls this ID a handle.
You change your code in two places. In the tool that creates a new record, such as an event, return a handle. In each tool that reads or changes the record, add the handle as an input.
What goes wrong without a handle
With OAuth sign-in, your MCP server knows which person is using Claude. But OAuth doesn't tell the MCP server which event the person means. If Ana is planning two events, her request to add a room could be for either event.
So without a handle, the MCP server has to guess. Suppose the MCP server picks the person's most recent event by default. Here's how that default goes wrong:
- Ana starts planning a team offsite.
- Ana starts planning a client workshop.
- Ana asks Claude to add room 3 to the offsite. The most recent event is the workshop, so the MCP server adds room 3 to the workshop.
Ana wanted room 3 for the offsite, but the room went to the workshop.
Looking up the event by name can fail too, because two events can have the same name.
A handle fixes both problems. Each event gets its own handle, and the handle never changes. Claude knows from the chat which event Ana means, so Claude sends the handle for that event.
A print shop's MCP server lets customers put together photo print orders by asking Claude, then check out themselves. The start_order tool begins an order, and the add_photo tool adds a photo to an order. A customer can have several unfinished orders. What should add_photo use to find the right order?
Add handles to your MCP server's tools
To add a handle, make two changes. In the room booking MCP server, the handle is named event_id:
- In
create_event, generate a uniqueevent_id. Save the new event under that ID, and return the ID to Claude. - Give
add_roomanevent_idinput. When Claude callsadd_room, use theevent_idto find the event.
Here's the simplest version of the two tools:
import uuid
events = {}
@mcp.tool()
def create_event(name: str) -> dict:
"""Start planning an event. Returns an event_id."""
event_id = str(uuid.uuid4()) # make the handle
events[event_id] = {"name": name, "rooms": []}
return {"event_id": event_id} # give the handle to Claude
@mcp.tool()
def add_room(event_id: str, room_id: int) -> str:
"""Book a room for an event. Needs the event_id from create_event."""
events[event_id]["rooms"].append(room_id) # find the event by its handle
return f"Booked room {room_id}."The text in triple quotes is each tool's description. The two descriptions tell Claude which tool returns the event_id and which tool takes the event_id as an input.
When Ana starts planning the offsite, create_event returns a result like this one:
{"event_id": "7106843b-7d69-4e36-a6c6-1a29a8ff2e0b"}This result stays in Claude's conversation with Ana. When Ana adds a room to the offsite, Claude reads the event_id from the conversation and sends the event_id to add_room.
If Ana starts a new conversation, Claude doesn't have the event_id. The offsite is still saved on your MCP server, though. So add a tool that lists the signed-in person's events and their IDs. Then Claude can find the offsite's event_id in the new conversation.
Rules for handles on a real MCP server
When you host a real MCP server that uses handles, follow three rules:
- Save what your tools create in a shared database. Anything your MCP server keeps in memory is lost when the server restarts. And if you run several copies of your MCP server(opens in new tab) to serve more people, the next tool call might go to a different copy. So keep everything in one database that all copies share.
- If handles expire, tell Claude when. If your MCP server deletes unfinished records after a set time, put the time limit in the description of the tool that returns the handle, so Claude can tell people how long they have. If Claude sends a handle that has expired or matches nothing, reply with an error message that says what to do next.
- Check who may use each handle.
- If people sign in to your MCP server with their own accounts, save who may use each handle. That might be only the creator, or everyone on a team. Then refuse any request from a person who isn't on that list. To find out which person sent a request, use the
subjectfield of the OAuth access token that comes with the request. Until you set that field,subjectisNonefor everyone. Add a resource to your MCP server(opens in new tab) explains how to set and read the field. - If people don't have their own accounts, anyone who has a handle can use it. Generate handles that are hard to guess, as
uuid.uuid4()does, and set a time limit.
- If people sign in to your MCP server with their own accounts, save who may use each handle. That might be only the creator, or everyone on a team. Then refuse any request from a person who isn't on that list. To find out which person sent a request, use the
An online store's MCP server keeps each shopping cart in memory for 24 hours and returns a cart_id. The store runs three copies of the MCP server. Seconds after Claude creates a cart, the add_item tool sometimes reports that no cart matches the cart_id. What should the store's developers change?
Key takeaways
- Return a handle from each tool that creates a new record, such as a cart or an event.
- Add the handle as an input to each tool that reads or changes the record.
- Save what your tools create in a shared database when you host your MCP server.
- If handles expire, put the time limit in the tool's description.
- If people sign in, save who may use each handle and refuse requests from anyone else. If they don't, make handles hard to guess.