Loading

Keep long-running MCP tools from timing out

Lesson 1310 min

When Claude calls an MCP tool, Claude Code waits for the tool to respond. If the tool takes too long to respond, the tool call times out, and Claude gets an error message instead of a result. You probably treat a large download the same way. If the progress bar keeps moving, you wait. If the bar stops for several minutes, you cancel.

To prevent a timeout, your MCP tool can send progress updates, formally called progress notifications. A progress update is a short message that says how far along the tool is.

For example, a company has an MCP server that lets staff book meeting rooms by asking Claude. The company has 12 rooms, and a tablet by each door shows the day's bookings.

The company's developers wrote the software that runs on the tablets. Each time they improve the software, they need to install the new version on all 12 tablets. So that Claude Code can install each new version for them, the developers added a tool named install_on_tablets to the MCP server. The tool works on one tablet at a time, and each installation takes about a minute.

The whole job takes about 12 minutes, but Claude Code waits only five minutes for this tool to respond. Without progress updates, Claude Code ends the tool call before the tool can finish.

With progress updates, the tool sends Claude Code a short message each time a tablet gets the new version. Every message starts the five-minute wait over. Since a message arrives about once a minute, Claude Code keeps waiting until all 12 tablets have the new version.

To keep a long-running MCP tool from timing out in Claude Code, make the tool send progress updates until its work is done.

How long Claude Code waits for a tool to respond

Claude Code has a built-in time limit for MCP tools, called the idle timeout. When Claude calls your tool, Claude Code starts a timer. Every time the tool sends a progress update, the timer goes back to zero. If the timer reaches the idle timeout before the tool finishes, Claude Code ends the tool call.

By default, the idle timeout depends on how Claude Code connects to your MCP server:

  • At a URL, over HTTP: five minutes.
  • On your own computer, over stdio: 30 minutes.

The idle timeout doesn't limit how long your tool can run in total. The idle timeout limits only how long your tool can go without sending a progress update. In the room booking example, Claude Code connects at a URL, so the limit is five minutes. But install_on_tablets can run for 12 minutes because the tool sends a progress update about once a minute.

If a tool does reach the idle timeout, Claude gets an error message like this one, where 300s means 300 seconds (five minutes):

plaintext
MCP server "rooms" tool "install_on_tablets" sent no response or progress for 300s; aborting.

Add progress updates to your tool's code

To send progress updates with the MCP Python SDK, make three changes to your tool's code:

  1. Start the function with async def instead of def. This change lets your tool send progress updates while the function is still running.
  2. Import Context, then add the parameter ctx: Context. This parameter gives your tool a way to send progress updates. You can change the name ctx, but the type must be Context. The SDK fills in the value, so Claude doesn't have to.
  3. Call await ctx.report_progress(...) whenever your tool finishes part of its work. In the parentheses, put a number that shows how much work is done so far. For example, a tool that copies files could send 1 after the first file, 2 after the second file, and so on. An integer or a decimal works, as long as the number goes up every time.

Here's install_on_tablets with all three changes:

python
from mcp.server.mcpserver import Context

@mcp.tool()
async def install_on_tablets(version: str, ctx: Context) -> str:
    """Install a software version on all 12 tablets."""
    for tablet in range(1, 13):  # tablets 1 to 12
        await install(version, tablet)  # takes about a minute
        await ctx.report_progress(tablet)  # send a progress update
    return "All 12 tablets have the new version."

The install_on_tablets tool installs the new version on one tablet, sends a progress update, and then moves on to the next tablet. Each progress update says how many tablets have the new version so far.

Choose how often to send progress updates

Send progress updates well under five minutes apart. Five minutes is the shorter of Claude Code's two default idle timeouts, so your tool won't time out over HTTP or stdio.

You can send a progress update each time your tool finishes part of its work, such as installing the new version on one tablet.

If one part of the work takes several minutes, send progress updates while your tool waits. For example, suppose all 12 tablets got the new version in a single 12-minute installation. Here's how install_on_tablets could send a progress update every 30 seconds until the installation is finished:

python
import asyncio

# Inside install_on_tablets:
await start_install(version)  # start the installation
seconds = 0
while not await install_finished():  # check whether it's done
    await asyncio.sleep(30)  # wait 30 seconds
    seconds += 30
    await ctx.report_progress(seconds)  # send a progress update

Set a maximum time for your tool to wait, too. Otherwise, if the work never finishes, your tool keeps sending progress updates and Claude Code could wait for hours.

Quick check

A company's MCP server has a tool named back_up_databases, which backs up three databases, one at a time. Each backup takes 10 minutes. The company's developers connect Claude Code to the MCP server at a URL. How can they keep the tool from timing out?

Keep your tool from timing out in the Claude app

Claude Code and the Claude app limit your tool in different ways:

  • Claude Code limits the time between progress updates. Each progress update gives your tool more time.
  • The Claude app limits the total time of a tool call. For a remote MCP server, the limit is four minutes on the web and desktop, so progress updates aren't enough to keep a long tool call running.

To stay within the Claude app's limit, split long work into several tool calls:

  1. Stop before four minutes are up. Make your tool return a result, even if the work isn't finished.
  2. Tell Claude what's left. For example, install_on_tablets could return this result: "Three of 12 tablets have the new version. Call this tool again to continue."
  3. Skip finished work. When Claude calls your tool again, make the tool pick up where it stopped.
Quick check

A company's accountants use the Claude app on the web. When they ask Claude to email this month's invoices, Claude calls a tool named send_invoices. Sending every invoice takes about 10 minutes, so the tool times out. How can the company's developers fix the tool?

Key takeaways

  • Claude Code ends a tool call if the tool goes too long without sending a progress update or a result.
  • Each progress update resets Claude Code's timer, so a tool that keeps sending progress updates has time to finish.
  • To send a progress update from your tool, call the MCP Python SDK's report_progress method.
  • Send progress updates often enough that Claude Code's timer never gets close to the idle timeout.
  • The Claude app has its own time limit, so split long work into several shorter tool calls.