Loading

Write error messages for your MCP tools

Lesson 610 min

When one of your MCP tools fails, your MCP server sends Claude an error message. Claude can't see the code your tool runs, so that error message is Claude's only clue about what went wrong.

To see why that matters, pretend you're Claude. You're connected to a company's MCP server for booking meeting rooms. You have two tools, and both use the company's booking API:

  1. find_available_rooms lists each available room's name and ID number.
  2. book_room books a room by its ID.

A staff member tells you, "Book room 612 for 10 a.m. tomorrow." You give book_room 612 as the room ID, and this error message comes back:

plaintext
Error executing tool book_room

What do you do next? Maybe 612 is the wrong ID. Maybe the room is already booked. Maybe the booking API is down. Each problem needs a different next step, and you can only guess which problem you have.

Suppose you got this error message instead:

plaintext
Error executing tool book_room: No room has the ID 612. Call find_available_rooms to look up the room's ID.

This time, you know what to do. You call find_available_rooms and learn that "Room 612" is only the name on the door. The room's ID is 17. You call book_room with 17, and the staff member gets the room.

In every error message, tell Claude what went wrong and what to do next.

Add error messages to your tool's code

In version 2 of the MCP Python SDK, each tool is a Python function, and you write the error messages inside that function. For each problem your tool can run into, add two things:

  1. A check that detects the problem, such as an if statement.
  2. A raise ToolError(...) line with your error message inside the parentheses. That line stops the function and sends the error message to Claude.

For example, book_room checks for a wrong room ID like this:

python
from mcp.server.mcpserver.exceptions import ToolError

@mcp.tool()
async def book_room(room_id: int, day: date, hour: int) -> dict[str, Any]:
    response = ...  # send the booking to the booking API
    if response.status_code == 404:  # no room has this ID
        raise ToolError(
            f"No room has the ID {room_id}. "
            "Call find_available_rooms to look up the room's ID."
        )
    ...

Each line of the error message tells Claude one thing:

  • What went wrong: No room has the ID {room_id}.
  • What to do next: Call find_available_rooms to look up the room's ID.

What happens without ToolError

Each result from your tool includes a field called isError, which is true when the tool failed. When a tool fails, the result needs two things:

  1. isError set to true. Otherwise, your error message looks like a successful answer.
  2. Your error message. Otherwise, Claude has to guess what went wrong.

Raising a ToolError sets isError to true and sends your error message. You could instead return the error message, or raise an ordinary Python error (called an exception) such as ValueError. But each of those alternatives leaves something out:

Code in your toolError message sent?isError set to true?
raise ToolError("...")YesYes
return {"error": "..."}YesNo
raise ValueError("...")NoYes

Choose the next step to include in an error message

Anthropic's guide to writing tools recommends error messages that give Claude a specific next step. If you're not sure what Claude should do next, ask yourself who can fix the problem. Here are three common answers, each with an example from the room booking MCP server:

  1. Claude can fix the problem.
    • Example: The staff member wants a room at 2 p.m., and Claude gives book_room the hour 2 when the tool expects 14.
    • Error message: Rooms can't be booked at 2 a.m. Use a 24-hour clock, such as 14 for 2 p.m.
  2. The person using Claude has to decide.
    • Example: The staff member wants a room on a holiday, when the office is closed. Only the staff member knows which other day would work.
    • Error message: The office is closed on January 1. Ask the staff member to choose another day.
  3. Neither Claude nor the person can fix the problem.
    • Example: The booking API is down, so find_available_rooms fails no matter what Claude changes.
    • Error message: The booking API isn't responding. Tell the staff member to try again later.
Quick check

A store manager asks Claude for last quarter's sales, so Claude asks the store's sales report tool for all three months. But the tool can report on only one month at a time, and the call fails. If the error message starts with "The date range is too long," what should it say next?

Catch exceptions from your tool's API calls

An if statement can't detect every problem. When the booking API doesn't respond, your tool has no response to check. Instead, the library that calls the API raises its own exception. That exception isn't a ToolError, so Claude gets no explanation:

plaintext
Error executing tool find_available_rooms

To explain the failure, catch the exception (intercept it in your own code) and raise a ToolError instead:

python
# Inside find_available_rooms:
try:
    rooms = await api.get("/rooms")  # call the booking API
except httpx2.RequestError:  # no response arrived
    raise ToolError(
        "The booking API isn't responding. "
        "Tell the staff member to try again later."
    )

In this code, api is the tool's connection to the booking API, and httpx2 is the library that provides the connection.

You don't need to catch every possible exception. Catch the ones you expect, such as a lost connection or a timeout. The SDK writes the rest to your MCP server's log so you can track down the cause.

Key takeaways

  • In every error message, tell Claude what went wrong and what to do next.
  • Raise a ToolError for each problem your tool can run into. If you return the error message instead, the failure looks like a successful answer.
  • Choose Claude's next step by asking who can fix the problem.
  • Tell Claude not to retry when a failed call might have changed data.
  • Catch the exceptions you expect, and replace them with your own error messages.