Loading

Give your MCP server a URL

Lesson 1010 min

You can run your MCP server locally or at a public URL. Locally, Claude Code starts it on your own computer, so only you can use it. At a public URL, Claude Code and the Claude app can connect to it from other computers.

For example, a company's developers have built an MCP server that lets Claude find and book meeting rooms. So far, the MCP server runs locally, and only the developers use it in Claude Code.

The rest of the staff want to book rooms too, using the Claude app on the web or on a phone. But a web page or a phone app can't start an MCP server on someone's computer. So the developers switch the MCP server to HTTP and put it on a hosting service.

For the MCP server's URL, the company picks https://rooms.example.com/mcp. Then an Owner of the company's Claude organization enters that URL in the organization settings, under Connectors. Each staff member then connects to the MCP server once, from their own list of connectors. After that, staff can book rooms by asking Claude in a chat.

To let other people use your MCP server, run it over HTTP, add sign-in, and host it at a public HTTPS URL.

What changes when an MCP server runs over HTTP

Switching to HTTP changes the transport, MCP's term for how an app and an MCP server exchange messages. To try HTTP on your own computer, you change only the mcp.run() line, which starts the MCP server. MCP has two main transports:

  1. The stdio transport, short for standard input and output, is what mcp.run() uses when you don't name a transport. Claude Code starts the MCP server on your computer for each session, and only you can use it.
  2. The Streamable HTTP transport uses a URL. You start the MCP server yourself, and an app connects to it at that URL. On your own computer, it's still only for you. On a hosting service, many people can use it.

Switch to HTTP in the MCP Python SDK

To switch the room booking MCP server to HTTP, the company's developers add one argument to mcp.run():

python
if __name__ == "__main__":
    mcp.run(transport="streamable-http")

Before hosting the MCP server, one of the developers tests the change on their own computer. They run this command to start the MCP server and leave it running:

bash
python path/to/server.py

The MCP server is ready when the terminal shows this line:

plaintext
INFO:     Uvicorn running on http://127.0.0.1:8000 (Press CTRL+C to quit)

The MCP server's URL is the address in that line plus /mcp, the SDK's default path. The 127.0.0.1 part is the developer's own computer, which also goes by the name localhost. So the full URL is http://localhost:8000/mcp, where 8000 is the port. Only programs on the developer's computer can reach that URL, so nobody else can use the MCP server yet.

Connect Claude Code to the MCP server's URL

Claude Code runs on the same computer as the MCP server, so it can connect to the localhost URL. The first terminal is busy running the MCP server, so the developer opens a second terminal. There, they add the MCP server to Claude Code:

bash
claude mcp add --transport http rooms-http \
  http://localhost:8000/mcp
  • The --transport http option tells Claude Code that the MCP server uses Streamable HTTP.
  • The name rooms-http is the developer's choice. It differs from rooms, the name of the stdio version the developers already use.

Next, the developer runs claude mcp list to check the connection:

plaintext
rooms-http: http://localhost:8000/mcp (HTTP) - ✔ Connected

If the URL is missing /mcp, the same check shows an error instead:

plaintext
rooms-http: http://localhost:8000 (HTTP) - ✘ Failed to connect — MCP endpoint not found at http://localhost:8000. Check the URL in your MCP config.

Once the check shows Connected, the developer can start Claude Code in the second terminal and ask for a room.

Host the MCP server for the Claude app

The Claude app connects to remote MCP servers from Anthropic's cloud, not from your computer, so it can't reach localhost. The MCP server needs a public HTTPS URL instead. Unlike Claude Code, the Claude app connects only on the standard HTTPS port, so leave the port number out of that URL.

In the company's URL, rooms.example.com is the hostname. Hosting the MCP server there takes four steps, in the order below.

Add sign-in

Without sign-in, anyone who has the URL can book rooms. The lesson Choose a sign-in option for your MCP server explains the options.

Accept requests over the network

On a hosting service, requests reach the MCP server over the network, so the company's developers also set host and allowed_hosts:

python
from mcp.server.transport_security import TransportSecuritySettings

security = TransportSecuritySettings(
    allowed_hosts=["rooms.example.com", "rooms.example.com:*"],
)

if __name__ == "__main__":
    mcp.run(
        transport="streamable-http",
        host="0.0.0.0",
        transport_security=security,
    )
  • The host="0.0.0.0" argument opens the MCP server to requests from the network. Without it, only programs on the same computer can reach the MCP server.
  • The allowed_hosts setting lists the MCP server's public hostname, and the SDK refuses requests sent to any other name. Sign-in still decides who can call the tools.
    • The ending :* matches any port number. The SDK's deployment guide says to list the public hostname both with and without that ending.
    • To run this code on your own computer too, add "localhost:*" to the list. On your own computer, leave out host="0.0.0.0" so that nobody else on your network can reach the MCP server.

Deploy to a hosting service

Deploy the code to a hosting service that handles HTTPS. The service passes each request on to the MCP server's port. That's 8000, the SDK's default, so set it in the service's settings. The SDK's deployment guide covers the other settings.

Enter the URL in the Claude app

In the Claude app, open the Plugins page. Select Add, then Add custom connector, and enter https://rooms.example.com/mcp. That makes the MCP server a custom connector, the Claude app's name for an MCP server added by URL. On Team and Enterprise plans, an Owner of the organization enters the URL in the organization settings instead. Each person then connects to the MCP server and signs in.

Quick check

A school's MCP server lets Claude look up class schedules. In testing, Claude Code connected to it at http://localhost:8000/mcp. The MCP server now runs on a hosting service at the hostname classes.example.com, and its path hasn't changed. Which URL should the school enter in the Claude app?

Key takeaways

  • To switch your MCP server to HTTP, add transport="streamable-http" to mcp.run().
  • Your MCP server's URL needs its path, which is /mcp by default.
  • The Claude app connects from Anthropic's cloud, so your MCP server needs a public HTTPS URL.
  • Add sign-in before you host your MCP server, unless all your tools are safe for anyone to use.
  • When you host your MCP server, set host="0.0.0.0" and list its hostname in allowed_hosts.