Loading

Test MCP tools with the MCP Inspector

Lesson 310 min

A company's developers have built an MCP server so that staff can book meeting rooms by asking Claude. The MCP server has two tools, find_available_rooms and book_room. If either tool is broken, the developers want to find out before a staff member does. How should they test them?

The obvious test is to connect the room booking MCP server to Claude Code and ask Claude for a room. But in that test, two things work together on every request. Claude decides which tool to call and what inputs to send, and the MCP server does the work.

Suppose a developer asks for a room for six people at 10 a.m. tomorrow, and Claude replies that no room is available. To check that reply, the developer first has to find out which tool Claude called and which inputs Claude sent. Only then can the developer look at what find_available_rooms did with those inputs.

The MCP Inspector is a testing tool made by the maintainers of MCP. The developers use it on their own computers, in a web browser or on the command line.

With the Inspector, the developers take Claude's place. They work from the same list of tools and choose a tool and its inputs themselves. The MCP server then sends them exactly the result it would send Claude. So if find_available_rooms misses an available room, the bug is in the MCP server.

Call each tool yourself in the MCP Inspector before you connect an MCP server to Claude.

Connect the MCP Inspector to a local MCP server

To connect the MCP Inspector to a local MCP server, give the Inspector the command that starts the MCP server. The Inspector then starts the MCP server itself and talks to it over MCP, just as Claude Code does.

For a Python MCP server like the room booking one, that command is python followed by the path to the server's file:

bash
npx @modelcontextprotocol/inspector python path/to/server.py

Run this command in the virtual environment where you installed the MCP Python SDK.

Node.js comes with the npx command, which downloads and starts the Inspector in one step. You don't install the Inspector first. The Inspector needs a recent version of Node.js, as listed in the Inspector's documentation.

If your MCP server reads an API key from an environment variable, such as ROOMS_API_KEY, add -e ROOMS_API_KEY=YOUR_KEY to the end of the npx command. Setting the variable in your terminal isn't enough, because the Inspector doesn't pass that variable on to the MCP server. Use -e for any other environment variable that your MCP server reads, such as the URL of a test API.

Once connected, the Inspector lets you:

  • list the MCP server's tools
  • call any tool with inputs you choose
  • read exactly what the MCP server sends back
  • see the MCP server's log, which helps when a call fails

The Inspector opens in a web browser by default. Adding --cli after inspector gives you the same abilities on the command line, one request at a time.

List the tools and call one yourself

The Inspector's Tools tab shows the MCP server's list of tools and the result of each call. On the command line, the Inspector prints both.

Once the developers connect the MCP server to Claude Code, Claude chooses from the same list of tools. Each time Claude calls a tool, it gets the same result that the Inspector shows. So read the list and the results the way Claude would, in two steps:

  1. Read the list of tools. Claude decides which tool to call by reading each tool's name and description. Check that every tool you wrote appears in the list and that each description says clearly what that tool does.
  2. Call each tool with inputs from a real request. Pick something staff would ask, such as a room for six people at 10 a.m. Then send the inputs that Claude would choose for that request. The result that the MCP server sends back should give Claude what it needs to answer the person who asked.

Here is the call to find_available_rooms for a room for six people at 10 a.m. on March 2, 2027, sent from the command line:

bash
npx @modelcontextprotocol/inspector --cli python path/to/server.py \
  --method tools/call --tool-name find_available_rooms \
  --tool-arg day=2027-03-02 --tool-arg hour=10 --tool-arg people=6

The Inspector prints what the MCP server sends back:

json
{
  "content": [
    {
      "type": "text",
      "text": "{\"available_rooms\":[{\"id\":3,\"name\":\"Room 215\",\"seats\":12}]}"
    }
  ],
  "structuredContent": {
    "available_rooms": [
      {
        "id": 3,
        "name": "Room 215",
        "seats": 12
      }
    ]
  },
  "isError": false
}

The MCP server found one available room: Room 215, which seats 12. The line "isError": false means the call worked.

The MCP Python SDK sends the list of available rooms in two fields, so Room 215's details appear twice:

  • The structuredContent field has the list as JSON.
  • The content field has the same JSON as text, for apps that read only content.

Find the cause of a failed tool call

When a tool call fails, Claude gets an error message from the MCP server. To read those error messages before a staff member runs into one, the developers make each tool fail on purpose. What the Inspector shows for each failure tells them where to look for the cause.

They break the room booking MCP server in four ways:

  1. A day input that isn't a date, such as tomorrow.
    • The Inspector shows an error message that names day.
    • The cause is in the error message: day should be a valid date.
  2. A booking for a room that doesn't exist, such as room 7.
    • The Inspector shows the error message that the developers wrote for book_room.
    • The cause is in the error message: "No room has the ID 7".
  3. A booking API that's down.
    • The Inspector shows only "Error executing tool find_available_rooms".
    • The cause is in the MCP server's log: "All connection attempts failed".
  4. A typo in the command that starts the MCP server.
    • The Inspector shows no result, only "Connection closed".
    • The cause is in that command.

In the browser, the Inspector shows the MCP server's log in its Console tab. On the command line, the log appears in the terminal.

Quick check

A developer at a delivery company makes an order tracking MCP server fail on purpose. When they call track_order, the MCP Inspector shows isError: true and only the text "Error executing tool track_order". Where should they look for the cause?

Test with the protocol version that Claude Code uses

To take Claude's place fully, the developers have to connect the Inspector to the MCP server the way Claude Code connects. MCP has versions, each named by a date. The Inspector and Claude Code don't always use the same one. Recent releases of Claude Code ask each MCP server for the 2026-07-28 version and use it if the MCP server supports it. By default, the Inspector uses the version before that one: 2025-11-25.

The developers test the room booking MCP server again with the 2026-07-28 version, which the Inspector calls "modern". They add --protocol-era modern to the command that starts the Inspector:

bash
npx @modelcontextprotocol/inspector --protocol-era modern python path/to/server.py

The same flag works on the command line, placed after --cli. The room booking MCP server returns the same results with both versions.

Key takeaways

  • Call each tool yourself in the MCP Inspector before you connect your MCP server to Claude.
  • Read each tool's name and description the way Claude would, because they decide which tool gets called.
  • Point your MCP server at test data before you call any tool that changes data.
  • Make each tool fail on purpose to see the error message Claude would get.
  • When a failed call doesn't say why, look in your MCP server's log.
  • Test with the version of MCP that Claude Code uses.