Loading

Build MCP tools around the tasks people ask Claude to do

Lesson 215 min

A company has an internal API that staff use to book meeting rooms in the company's offices. The company is building an MCP server so that staff can book rooms by asking Claude. Which tools should the server give Claude?

The developers building the server could give Claude one tool for each of the API's four endpoints. But staff ask Claude for tasks that use more than one endpoint, such as "Find a room for six people at 10 a.m." With one tool per endpoint, Claude would need two tool calls for that one task.

Give Claude one tool for each task, and let that tool call every API endpoint the task needs.

Group API endpoints into tasks

The room booking API's four endpoints serve two tasks: finding an available room and booking it. So the room booking MCP server would need only two tools:

EndpointWhat it doesTool that uses it
GET /roomsLists roomsfind_available_rooms
GET /bookings?day=Lists a day's bookingsfind_available_rooms
POST /bookingsAdds a bookingbook_room
DELETE /bookings/{id}Cancels a bookingNone, because neither task needs it

Keeping finding and booking in separate tools means staff don't have to confirm every search. In chat, if Claude is in Manual mode, it asks the person using Claude to confirm before it uses a tool. The person can choose to always allow a tool that only reads data, such as find_available_rooms, and still confirm each booking. With one tool for both, always allowing searches would allow bookings too.

Quick check

A recipe website has an API with three endpoints. One searches recipes by keyword, one gets a recipe's cooking time, and one saves a recipe to a person's list. People ask Claude things like "Find a vegetarian dinner that takes under 30 minutes and save it." Which tools should the website's MCP server give Claude?

Set up an MCP server in Python

To build your own MCP server, first install the MCP Python SDK, the official Python library for MCP. Run this command in a new virtual environment with Python 3.11 or later:

bash
pip install "mcp[cli]"

Next, create a file named server.py. Here is that file for the room booking MCP server, with no tools yet:

python
from datetime import date
from typing import Any

import httpx2  # an HTTP library that comes with the SDK
from mcp.server import MCPServer
from mcp.server.mcpserver.exceptions import ToolError
from mcp.types import ToolAnnotations

mcp = MCPServer("rooms")

# your tools use this connection to call the booking API
api = httpx2.AsyncClient(base_url="https://booking.example.com")

# your tools go here

if __name__ == "__main__":
    mcp.run()

The line mcp = MCPServer("rooms") creates the MCP server, and mcp.run() starts the MCP server. You'll use the mcp variable and the imports at the top of the file to write your tools.

The room booking API is fictional, so you can't run the tools in this lesson. For an example that you can run, see the SDK's getting started guide.

Write a tool with the MCP Python SDK

When you use the MCP Python SDK, you write each tool as a Python function and put @mcp.tool() on the line above it. Here is the top of find_available_rooms, written with version 2 of the SDK:

python
@mcp.tool(annotations=ToolAnnotations(read_only_hint=True))
async def find_available_rooms(
    day: date, hour: int, people: int = 1
) -> dict[str, Any]:
    """Find rooms that are available for one hour and seat enough people."""

The rest of the function calls the made-up booking API and returns the available rooms.

Claude never sees this code. Claude gets a tool definition that the SDK builds from the function. Here are the definition's main parts:

json
{
  "name": "find_available_rooms",
  "description": "Find rooms that are available for one hour and seat enough people.",
  "inputSchema": {
    "type": "object",
    "properties": {
      "day": {"type": "string", "format": "date"},
      "hour": {"type": "integer"},
      "people": {"type": "integer", "default": 1}
    },
    "required": ["day", "hour"]
  },
  "annotations": {"readOnlyHint": true}
}

The function's name became the tool's name, and the docstring became the description. The input schema lists the inputs Claude can send and their types. The SDK took those types from the type hints, such as int in hour: int. Claude relies on the name, description and input schema to call the tool correctly, so each one needs to be clear.

Claude must always send day and hour, because they have no default value. Claude can leave out people, which then defaults to 1.

When Claude asks for a room for six people at 10 a.m., find_available_rooms returns this result:

json
{"available_rooms": [{"id": 3, "name": "Room 215", "seats": 12}]}

The API's GET /rooms endpoint also returns each room's floor and cost center, but the tool leaves them out. Everything a tool returns goes into Claude's context, so fields that Claude doesn't need only take up space.

Log messages from a local MCP server

While building a tool, you might be tempted to add print() to see what the tool is doing. On a local MCP server, you usually won't see the printed text.

Calling mcp.run() starts the server over stdio, short for standard input and output. That means an app such as Claude Code starts the server as a program on the same computer. Claude Code then sends the server messages through the server's standard input. The server answers through its standard output, which is where print() writes.

So on a stdio server, only MCP messages can go to standard output. That output goes to Claude Code instead of your terminal, which is why you don't see the printed text.

Log with Python's logging module instead. The module writes each line right away to standard error, a separate output that apps can show you as the server's log:

python
import logging

logger = logging.getLogger(__name__)

# Inside a tool:
logger.info("Searching rooms")  # goes to standard error right away
print("Searching rooms")        # doesn't show up while the server runs

Add a tool that changes data

Booking a room is riskier than finding one. Suppose the booking API saves the booking and then times out before it replies. The tool doesn't receive a reply and treats the call as failed, but the room is booked. If Claude then tries again, the person ends up with two bookings.

To guard against problems like this, any tool that changes data needs three things:

  1. An error message that tells Claude not to retry. When the API doesn't reply, book_room can't tell whether the booking went through. So the error message from book_room says the booking may or may not have gone through. The error message also asks Claude not to try again and to have the person check.
  2. A real error. Raising ToolError marks the result as failed. A message returned as a plain string would come back as a successful result.
  3. Annotations that say it changes data. read_only_hint=False tells Claude the tool changes data, so Claude may ask the person to confirm each booking. destructive_hint=False says the tool only adds new data. A tool that edits or deletes existing data would get destructive_hint=True.

Here is how book_room does all three, with the call to the API left out:

python
@mcp.tool(
    annotations=ToolAnnotations(
        read_only_hint=False, destructive_hint=False
    ),
)
async def book_room(room_id: int, day: date, hour: int) -> dict[str, Any]:
    """Book a room for one hour. Use an id from find_available_rooms."""
    try:
        response = ...  # use await api.post() to send the booking
    except httpx2.RequestError:  # the API didn't reply
        response = None

    if response is None or response.status_code >= 500:
        raise ToolError(
            "The booking may or may not have gone through. "
            "Do not retry or book another room. Ask the person to check."
        )
    if response.status_code == 404:
        raise ToolError(
            f"No room has the ID {room_id}. "
            "Call find_available_rooms to look up the room's ID."
        )
    ...  # check for other errors, then report that the room is booked

A status code of 500 or higher means the API failed, possibly after saving the booking, so Claude shouldn't retry. A 404 means the room doesn't exist. In that case, nothing was booked, so Claude can safely try again with the right ID.

Quick check

A food delivery company's MCP server has a place_order tool that runs after the person confirms the order. The company's API times out while the tool is placing an order. Which reply from place_order keeps the person safest?

Secure an MCP server before real users connect

The room booking MCP server now works on a developer's computer. Before staff start using it, the server needs four protections that the MCP specification requires of every server:

  1. Validate inputs. Type hints such as int check only types, so the server would accept hour 99. To accept only hours 0 to 23, replace hour: int with hour: Annotated[int, Field(ge=0, le=23)]. The ge value is the minimum, and the le value is the maximum. Import Annotated from typing and Field from pydantic.
  2. Control access. Only people allowed to book rooms should be able to book them.
  3. Rate limit tool calls. One caller shouldn't be able to book every room.
  4. Sanitize outputs. A room name from the API shouldn't be able to pass instructions to Claude.

If the API needs a key, keep the key in an environment variable that the server reads. A key in committed code, a URL or a log can leak.

Key takeaways

  • Give Claude one tool for each task, and let that tool call every API endpoint the task needs.
  • Put reading and changing data in separate tools, so in Manual mode, the person using Claude can always allow lookups and still confirm changes.
  • Write each tool's name, docstring and type hints with Claude in mind, because Claude never sees the code.
  • Return only the fields Claude needs, because everything a tool returns goes into Claude's context.
  • On a stdio server, log with logging instead of print() because only MCP messages can go to standard output.
  • When a tool that changes data can't tell whether the change went through, say so in the error message and ask Claude not to retry.
  • Give every tool annotations that say whether it changes data, so Claude can decide when to ask the person using Claude to confirm.
  • Before real users connect, make the server validate inputs, control access, rate limit tool calls and sanitize outputs.