Loading

Write descriptions for your MCP tools

Lesson 510 min

Claude can call your MCP tools but never sees the code those tools run. Instead, Claude reads each tool's name, description, and inputs. From those alone, Claude chooses a tool and decides what values to give it, such as which day and hour.

To see what that's like, pretend you're Claude. You're connected to a company's MCP server for booking meeting rooms. A staff member tells you, "I need a room with a projector. Six of us are meeting at 2 p.m. tomorrow." You have a tool called find_available_rooms. Here's all you know about it:

  • Description: "Find rooms that are available for one hour and seat enough people."
  • Inputs (the values you give the tool): day (a date), hour (a whole number), and people (a whole number)

Is this the right tool for finding a room with a projector? And for 2 p.m., do you set hour to 2 or 14?

You have to guess. Even worse, if you guess wrong, no error message warns you. As it turns out, the tool doesn't check equipment, and it takes 2 to mean two in the morning. So you could offer the staff member a room with no projector, then book it for two in the morning.

The tool's developer knew that the tool doesn't check equipment and that hour uses a 24-hour clock. But the developer didn't think to put either fact in the description. A few more sentences would save Claude from guessing.

For each tool, write down what it does, when to use it, what it can't do, and which values each input expects.

Put the tool description in the docstring

With the MCP Python SDK, you write each tool as a Python function. The SDK builds the tool definition that Claude reads from three parts of that function. Here's the top of find_available_rooms:

python
@mcp.tool()
async def find_available_rooms(
    day: date, hour: int, people: int = 1
) -> dict[str, Any]:
    """Find rooms that are available for one hour and seat enough people."""
    ...

And here are the main parts of the tool definition that the SDK builds from it:

json
{
  "name": "find_available_rooms",
  "description": "Find rooms that are available for one hour and seat enough people.",
  "inputSchema": {
    "properties": {
      "day": {"format": "date", "type": "string"},
      "hour": {"type": "integer"},
      "people": {"default": 1, "type": "integer"}
    }
  }
}

Each part of the definition comes from one part of the function:

  1. The function's name becomes the tool's name.
  2. The docstring (the text in triple quotes) becomes the description.
  3. The inputs and their type hints become the inputSchema. A type hint, such as int in hour: int, says what kind of value an input takes.

So the docstring is where you would tell Claude about the tool, such as the fact that it doesn't check equipment. The type hints are where you would tell Claude about each input, such as the 24-hour clock for hour. The next two sections show what to write in the tool description and in the description of each input.

Decide what the tool description should say

When someone asks Claude for something, Claude reads each tool's description to decide which tool, if any, can help. It's tempting to just say what the tool does and not provide any other information. But a good description tells Claude three things:

  • What it does: the job the tool performs, such as finding available rooms.
  • When to use it: the situations where this tool is the right choice, and the ones where Claude should use another tool or none.
  • What it can't do: the limits Claude can't see for itself, such as information the tool doesn't return.

Anthropic's guide to defining tools recommends at least three or four sentences per description.

To find what your description is missing, try it against things people are likely to ask Claude. For example, here are three things a staff member might ask. Each one shows a sentence to add to the description of find_available_rooms:

  1. "Book me a room for six people."
    • Claude might call book_room first, without the room ID that only find_available_rooms provides.
    • Add: Use this tool to get a valid room ID before calling book_room.
  2. "Who booked the boardroom at 2 p.m.?"
    • Claude might call find_available_rooms, which shows only rooms that nobody has booked.
    • Add: Do not use this tool to see who booked a room.
  3. "Find me a room with a projector."
    • Claude might assume the rooms that come back have projectors.
    • Add: It returns each room's ID, name, and seat count but no equipment details.

With those three sentences added, the docstring reads:

python
"""Find rooms that are available for one hour and seat enough people.

Use this tool to get a valid room ID before calling book_room.
Do not use this tool to see who booked a room.
It returns each room's ID, name, and seat count but no equipment details.
"""

When a staff member asks for a room with a projector, Claude no longer has to guess. Claude can list the available rooms and explain that the tool doesn't show which ones have projectors.

Quick check

An online store's MCP server has a tool with a one-line description: "Search a customer's orders." A customer asks Claude, "What did I order two years ago?" All three sentences below are true of the tool. Which one should you add to the description to help Claude respond?

Describe each input

A tool's inputs are the values Claude gives it on each call, such as day, hour, and people for find_available_rooms. Each input has a type, the kind of value it takes, such as a date or a whole number. But the type doesn't say how Claude should pick the value. The type hint hour: int says only that the hour is a whole number. It doesn't say whether the hours run from 1 to 12 or from 0 to 23, so for 2 p.m. Claude could send 2 or 14.

To fix that, give hour a description that says which range it uses. Compare two possible descriptions:

  1. "The hour." This description repeats the input's name, so 2 p.m. could still be 2 or 14.
  2. "Start hour on a 24-hour clock (2 p.m. is 14)." A 24-hour clock runs from 0 to 23, and the example shows that 2 p.m. is 14, so Claude has only one choice.

Add the second description to the type hint for hour:

python
from typing import Annotated
from pydantic import Field

@mcp.tool()
async def find_available_rooms(
    day: date,
    hour: Annotated[
        int, Field(description="Start hour on a 24-hour clock (2 p.m. is 14).")
    ],
    people: int = 1,
) -> dict[str, Any]:
    ...

This is how the MCP Python SDK's docs describe an input: wrap the type in Annotated and add a Field, from the Pydantic library, with a description. The type stays int, and Claude sees the description next to it in the tool definition:

json
"hour": {
  "description": "Start hour on a 24-hour clock (2 p.m. is 14).",
  "type": "integer"
}

You'd describe day and people the same way. In your own tools, take particular care with inputs that have a unit or a format:

  • A duration could be in minutes or hours.
  • A price could be in dollars or cents.
  • A country could be a name (Germany) or a code (DE).

You can also give an input a minimum (ge) and a maximum (le), such as 0 and 23 for hour. Put both limits in the same Field as the description: Field(ge=0, le=23, description="..."). Claude then sees the limits in the tool definition, and the SDK rejects any value outside those limits.

Key takeaways

  • Describe each tool in its docstring, because the docstring becomes the description Claude reads.
  • Say what each tool does, when to use it, and what it can't do.
  • Describe each input so Claude knows exactly which value to give it.
  • Check your descriptions against what people really ask Claude, to find where Claude would have to guess.